# Step 4: Clinical Protocol Operations and Statistics

## Purpose

This subskill generates the operational, assessment, and statistical sections (8-11) of a clinical study protocol. It adds efficacy and safety assessments, adverse event reporting, statistical analysis plan with sample size calculation, regulatory/operational considerations, and references to complete the protocol.

## Prerequisites

**Required Files:**
- `waypoints/intervention_metadata.json` (must contain `protocol_template` field from Step 2)
- `waypoints/01_clinical_research_summary.json`
- `waypoints/02_protocol_foundation.md` (sections 1-5 from Step 2)
- `waypoints/03_protocol_intervention.md` (sections 6-7 from Step 3)
- `waypoints/02_protocol_metadata.json` (must show step_3_status: "completed")
- `scripts/sample_size_calculator.py` (for sample size calculation)

## What This Subskill Does

1. Verifies Step 3 completion
2. **Performs sample size calculation** (asks user for parameters, runs calculator script)
3. Reads protocol template (from metadata) and shared guidance
4. Synthesizes operational and statistical content for Sections 8-11
5. Creates new file `waypoints/04_protocol_operations.md` with Sections 8-11
6. **Concatenates all protocol sections** into `waypoints/02_protocol_draft.md`
7. Updates protocol and intervention metadata

## Execution Flow

### Step 1: Verify Phase 3 Completion

Read `waypoints/02_protocol_metadata.json` and verify:
- `step_3_status` is "completed"
- `waypoints/02_protocol_foundation.md` exists (Sections 1-5)
- `waypoints/03_protocol_intervention.md` exists (Sections 6-7)

**If Step 3 not completed:**
```
Error: Step 3 must be completed before Phase 4.
Phase 3 status: [current status]

Please complete Step 3 first to generate intervention details (Sections 6-7).
```
Exit.

**If Phase 3 completed:** Proceed to Step 2.

### Step 2: Calculate Sample Size

**BEFORE generating Section 9, perform sample size calculation.**

#### 2.1 Extract Endpoint Information

Read from `waypoints/02_protocol_draft.md` Section 3 (Objectives and Endpoints):
- Primary endpoint description
- Classify endpoint type:
  - Continuous: Mean change, score change (e.g., "Mean change from baseline in systolic blood pressure")
  - Binary: Proportion, success rate, response rate (e.g., "Proportion of participants achieving treatment success")
  - Time-to-event: Survival, time to progression (Note: Not commonly used for primary endpoint in Phase 2/3, but possible)

#### 2.2 Determine Study Design

From Section 4 (Study Design):
- RCT (randomized controlled trial) vs Single-arm
- Superiority vs Non-inferiority

#### 2.3 Prompt User for Statistical Parameters

**For CONTINUOUS endpoints:**

Ask user conversationally:
```
📊 Sample Size Calculation - Continuous Endpoint

Primary Endpoint: [From Section 3, e.g., "Mean reduction in systolic blood pressure at 6 months"]

To calculate sample size, I need the following information from you:

1. Expected effect size (mean difference between groups):
   Based on similar trials from Phase 1: [e.g., "5 mmHg reduction expected"]

   Please confirm or provide your expected effect size (as a number): ___

2. Expected standard deviation:
   Based on similar trials from Phase 1: [e.g., "Standard deviation typically 15 mmHg"]

   Please confirm or provide expected standard deviation: ___

3. Study design (default: superiority):
   - Superiority (showing intervention is better than control)
   - Non-inferiority (showing intervention is not worse than control)

   Your choice (superiority/noninferiority, default: superiority): ___

Optional parameters (press Enter to use defaults):
- Alpha (Type I error rate): 0.05 (5%)
- Power: 0.80 (80%)
- Expected dropout rate: 0.15 (15%)

Would you like to customize these optional parameters? (Yes/No, default: No)
```

If user wants to customize optional parameters, ask for each.

**For BINARY endpoints:**

Ask user conversationally:
```
📊 Sample Size Calculation - Binary Endpoint

Primary Endpoint: [From Section 3, e.g., "Treatment success rate at 6 months"]

To calculate sample size, I need the following information from you:

1. Expected proportion in CONTROL group:
   Based on similar trials from Phase 1: [e.g., "60% success rate in control"]

   Please provide control group proportion (0 to 1, e.g., 0.60 for 60%): ___

2. Expected proportion in TREATMENT group:
   Based on similar trials from Phase 1: [e.g., "75% success rate in treatment"]

   Please provide treatment group proportion (0 to 1, e.g., 0.75 for 75%): ___

3. Study design (default: superiority):
   - Superiority (showing intervention is better than control)
   - Non-inferiority (showing intervention is not worse than control)

   Your choice (superiority/noninferiority, default: superiority): ___

Optional parameters (press Enter to use defaults):
- Alpha (Type I error rate): 0.05 (5%)
- Power: 0.80 (80%)
- Expected dropout rate: 0.15 (15%)

Would you like to customize these optional parameters? (Yes/No, default: No)
```

**For TIME-TO-EVENT endpoints (if applicable):**

Note: Sample size calculator may not support time-to-event. If primary endpoint is time-to-event, use pattern-based approach from similar trials in Phase 1, and add disclaimer.

#### 2.4 Run Sample Size Calculator Script

**For non-inferiority designs, do not run the calculator,** whether the design comes from Section 4 (step 2.2) or from the user's answer at 2.3. The calculator has no option for a non-inferiority margin, so it cannot size these trials. Instead, follow the "If script fails" steps in 2.5, and show the "If sample size calculation fails" warning under Error Handling with `[error message]` replaced by "The calculator cannot size non-inferiority trials because it takes no non-inferiority margin." If Section 4 and the user's answer at 2.3 name different designs (keeping the superiority default counts as an answer), also tell the user that they differ, so they can correct whichever one is wrong.

**BEFORE running the calculator, display this message to the user:**

```
🔬 Calculating Sample Size

Running statistical power calculation with your parameters...

This will:
• Calculate the required sample size per arm
• Adjust for expected dropout rate
• Generate detailed assumptions for the statistical section
• Save results to waypoints/02_sample_size_calculation.json

Please wait while the calculation completes.
```

**For continuous endpoints:**

```bash
python scripts/sample_size_calculator.py \
  --type continuous \
  --effect-size [user provided value] \
  --std-dev [user provided value] \
  --alpha [user provided or 0.05] \
  --power [user provided or 0.80] \
  --dropout [user provided or 0.15] \
  --design superiority \
  --output waypoints/02_sample_size_calculation.json
```

**For binary endpoints:**

```bash
python scripts/sample_size_calculator.py \
  --type binary \
  --p1 [control proportion] \
  --p2 [treatment proportion] \
  --alpha [user provided or 0.05] \
  --power [user provided or 0.80] \
  --dropout [user provided or 0.15] \
  --design superiority \
  --output waypoints/02_sample_size_calculation.json
```

**AFTER running the calculator successfully, display this message to the user:**

```
✅ Sample Size Calculation Complete

Results:
• Sample Size Per Arm: [n_per_arm from calculation]
• Total Sample Size (Unadjusted): [n_total from calculation]
• Adjusted for Dropout ([dropout]%): [adjusted_n_total from calculation]
• Final Enrollment Target: [adjusted_n_total] participants

These results will be incorporated into Section 9.2 (Sample Size Determination) of the protocol.
```

#### 2.5 Read Calculation Results

If script succeeds:
- Read `waypoints/02_sample_size_calculation.json`
- Extract:
  - Endpoint type
  - Sample size per arm (n_per_arm)
  - Total sample size (n_total)
  - All input assumptions (effect_size, std_dev or p1/p2, alpha, power, dropout)
  - Adjusted sample size accounting for dropout

If script fails:
- Use pattern-based approach: Look at similar trials from Step 1 research, use their enrollment numbers
- Do not use a `waypoints/02_sample_size_calculation.json` left from an earlier run. Wherever later instructions in this file use the calculation results or that file, use the enrollment target from similar trials instead; wherever they report the calculation as completed or the file as created, say the calculation was not performed (in Step 6, set `sample_size_calculated` to false).
- Add prominent disclaimer: "Sample size calculation could not be performed. Enrollment target based on similar trials: [NCT numbers]. Requires biostatistician review and validation."

### Step 3: Read Protocol Template and Shared Guidance

1. Read `waypoints/intervention_metadata.json` to get the `protocol_template` and `template_source` field values
2. **Read the protocol template file:**
   - The path is stored in `protocol_template` field (could be `assets/[name].md` OR a user-provided path)
   - Read the file at that path (focus on Sections 8-11)
   - Note: The `template_source` field indicates whether this is `"directory"` or `"user_provided"` (for logging/debugging only)
3. Read `waypoints/02_protocol_foundation.md` and `waypoints/03_protocol_intervention.md` to understand existing context (especially study design, endpoints, population, and Schedule of Activities)

**Internalize:**
- Template structure for Sections 8-11
- Content depth targets from shared guidance
- Sample size calculation results (from Step 2)
- Quality principles (comprehensive over brief, specific over generic)

### Step 4: Synthesize Operations and Statistics Content

Generate Sections 8-11 following template structure, adapted for this specific intervention and indication.

**Use data from:**
- Sample size calculation results (`waypoints/02_sample_size_calculation.json`)
- Intervention metadata
- Phase 1 clinical research summary
- Existing protocol draft (Sections 1-8)

**Follow guidance from:**
- Selected protocol template from Step 3 (structure, regulatory requirements)

---

## Section Generation Instructions

### Section 8: STUDY ASSESSMENTS AND PROCEDURES (800 lines)

#### 8.1 Efficacy Assessments (100 lines)

**Primary Endpoint Measurement** (40 lines):
- Endpoint name: [From Section 3]
- Detailed description of measurement procedure
- Instrument or scale used: Include name, range, clinically meaningful difference
  - If validated scale: Cite validation reference, describe domains
  - If clinical measurement: Describe procedure in detail
- Timing of assessments: Reference Schedule of Activities (Section 2.3)
- Who performs assessment: Trained investigator, blinded assessor, central reader, participant self-report
- Standardization procedures: Training requirements, quality control procedures, calibration (for devices)
- Data collection: Source documents, eCRF entry

**Secondary Endpoint Measurements** (60 lines):

For EACH secondary endpoint (2-5 endpoints):
- Endpoint name: [From Section 3]
- Measurement procedure: Similar detail as primary
- Validated instrument specification: Name, version, scoring
- Timing: Per SoA
- Assessor: Who performs
- Quality control

**Common validated instruments** (examples - use appropriate for indication):
- Quality of life: EQ-5D-5L, EORTC QLQ-C30, SF-36
- Symptom scales: Disease-specific scales
- Functional assessments: Karnofsky, ECOG, Barthel Index
- Cognitive assessments: MMSE, MoCA
- Imaging criteria: RECIST v1.1 for solid tumors, Lugano for lymphoma

#### 8.2 Safety and Other Assessments (200 lines)

**Laboratory Tests** (60 lines):
- Timing: Reference Schedule of Activities
- Hematology specifications:
  - Complete blood count (CBC) with differential
  - Parameters: WBC, RBC, hemoglobin, hematocrit, platelets, ANC, lymphocytes, monocytes, eosinophils, basophils
  - Method: Automated hematology analyzer
  - Fasting: Not required
- Chemistry panel specifications:
  - Comprehensive metabolic panel
  - Parameters: Sodium, potassium, chloride, CO2, glucose, BUN, creatinine, calcium, albumin, total protein, alkaline phosphatase, ALT, AST, total bilirubin
  - Additional: Creatinine clearance (calculated by Cockcroft-Gault equation)
  - Fasting: Specify if required for glucose
- Coagulation (if relevant): PT/INR, aPTT
- Urinalysis (if relevant): Dipstick or microscopic
- Disease-specific labs: Thyroid function, cardiac biomarkers, tumor markers, etc.
- Sample handling: Collection, processing, storage, shipping to central lab
- Reference ranges: Local lab normal ranges

**Imaging** (40 lines):
- Modality: CT, MRI, PET, X-ray, ultrasound
- Anatomical coverage: Chest/abdomen/pelvis, brain, etc.
- Protocol specifications: Contrast vs non-contrast, slice thickness, image acquisition parameters
- Timing: Per Schedule of Activities
- Quality control: Central imaging review (if applicable)
- Assessment criteria: RECIST v1.1, modified RECIST, WHO criteria
- Image storage: PACS, DICOM format

**Physical Examinations** (30 lines):
- Complete physical examination: Baseline and final visit - all body systems
- Directed physical examination: Interim visits - focus on intervention-related findings
- Components: General appearance, vital signs, HEENT, cardiovascular, pulmonary, abdominal, neurological, musculoskeletal, skin
- Disease-specific exams: Tumor measurements, neurological exam, etc.

**Vital Signs** (20 lines):
- Parameters: Blood pressure, heart rate, respiratory rate, temperature, oxygen saturation
- Measurement procedures: Position (seated, supine), rest period before measurement, equipment specifications
- Timing: Per SoA
- Clinically significant changes: Define thresholds requiring action

**Electrocardiogram (ECG)** (if required) (30 lines):
- Type: 12-lead ECG
- Timing: Per SoA
- Interpretation: Investigator interpretation, central reading (if applicable)
- QTc calculation: Specify formula (Fridericia, Bazett)
- QTc prolongation criteria: Define threshold for concern (e.g., QTc >480 ms or increase >60 ms from baseline)

**Cardiac Assessments** (if required) (30 lines):
- Echocardiogram or MUGA scan
- Left ventricular ejection fraction (LVEF)
- Timing: Per SoA
- LVEF decline criteria: Define threshold for dose modification or discontinuation

**Disease-Specific Assessments** (30 lines):
- Tumor measurements: Bidimensional or RECIST
- Symptom scores: Disease-specific validated scales
- Functional assessments: ADL, IADL
- Other disease-specific measures

**Quality Control for All Assessments** (20 lines):
- Training of assessors: Required training, certification
- Standard operating procedures: SOPs for each assessment
- Calibration: Equipment calibration schedules
- Data quality checks: Range checks, consistency checks
- Central review: Specify assessments requiring central review

---

#### 8.3 Adverse Events and Serious Adverse Events (300 lines)

**CRITICAL: Generate ALL subsections 8.3.1-8.3.9 with complete regulatory definitions.**

**8.3.1 Definition of Adverse Events (AE)** (20 lines):
- ICH-GCP definition: Any untoward medical occurrence in a participant administered a pharmaceutical product or medical device, whether or not related to treatment. Includes unfavorable signs, symptoms, or disease temporally associated with intervention use.
- Examples in this study context: [List 5-10 anticipated AEs based on intervention]
- Distinguish AEs from expected disease symptoms: [Specify how to differentiate]
- Pre-existing conditions: Worsening = AE

**8.3.2 Definition of Serious Adverse Events (SAE)** (20 lines):
- Regulatory definition per 21 CFR 312.32 (drugs) or 21 CFR 812.3(s) (devices)
- SAE criteria (any one of):
  1. Death
  2. Life-threatening
  3. Hospitalization (new or prolonged)
  4. Persistent/significant disability
  5. Congenital anomaly/birth defect
  6. Important medical event requiring intervention
- Exclusions: Planned protocol hospitalizations, elective procedures, social admissions
- Examples: [List 5-10 potential SAEs for this intervention]

**8.3.3 Classification of an Adverse Event** (100 lines):

*8.3.3.1 Severity of Event* (30 lines):
- CTCAE v5.0 grading system (Common Terminology Criteria for Adverse Events)
- **Grade 1 (Mild):** Asymptomatic/mild; no intervention; [2-3 examples for intervention]
- **Grade 2 (Moderate):** Minimal intervention indicated; limiting instrumental ADL; [2-3 examples]
- **Grade 3 (Severe):** Medically significant; hospitalization/disabling; limiting self-care ADL; [2-3 examples]
- **Grade 4 (Life-threatening):** Urgent intervention indicated; [2-3 examples]
- **Grade 5 (Death):** Death related to AE

**Important:** Severity (Grade) ≠ Seriousness (SAE). Example: Grade 1 reaction requiring hospitalization = SAE.

**CTCAE reference:** https://ctep.cancer.gov/protocoldevelopment/electronic_applications/ctc.htm

*8.3.3.2 Relationship to Study Intervention* (30 lines):

**5-point attribution scale:**
- **Not Related:** Clearly explained by other causes; [1 example]
- **Unlikely:** Doubtfully related; alternatives more likely; [1 example]
- **Possible:** Reasonable temporal relationship but other factors possible; [1 example]
- **Probable:** Likely related; alternatives less likely; [1 example]
- **Definite:** Clear temporal relationship, known pattern, no other explanation; [1 example]

**Assessment:** Investigator assesses each AE; document rationale; when uncertain, use "Possible" or "Probable"

**Reporting:** Related = Possible/Probable/Definite; Unrelated = Not Related/Unlikely; Unexpected related SAEs require expedited FDA reporting

*8.3.3.3 Expectedness* (20-40 lines):
- **Expected:** Listed in Investigator's Brochure, device labeling/IFU, Protocol Section 3.3, or FDA-approved labeling
- **Unexpected:** Not listed OR greater severity/frequency/different body system than listed

**SUSAR:** Suspected Unexpected Serious Adverse Reaction = Unexpected + Related + Serious (requires expedited FDA/IRB reporting)

**Reference documents for this study:** [List specific IB, device labeling, Protocol Section 3.3]

**8.3.4 Time Period and Frequency for Event Assessment and Follow-Up** (50 lines):

**AE Collection Start:**
- AE collection begins: At time of informed consent OR at first dose of study intervention (specify)
- Pre-treatment AEs: AEs occurring after consent but before first dose are captured as baseline conditions (medical history)

**AE Collection End:**
- For drugs: AE collection ends 30 days after last dose of study intervention
- For devices: AE collection may extend longer (specify: 90 days, 6 months, or through final visit) depending on device type and potential for late effects
- For long-acting agents or biologics: May extend AE collection period (specify)
- SAEs: Continue to collect SAEs beyond 30-day period if related to study intervention

**Frequency of Assessment:**
- At each study visit per Schedule of Activities (Section 2.3)
- Continuous: Participants instructed to report new symptoms immediately between visits (provide contact information)
- Elicited by investigator: "Have you had any health problems since your last visit?"
- Volunteered by participant: Any symptoms volunteered by participant

**Follow-Up:**
- AEs followed until: Resolution, stabilization, or determination that event is unlikely to resolve (chronic condition)
- Ongoing AEs at study completion: Continue follow-up until resolution or for 30 days after last dose (minimum)
- SAEs: Follow until resolution or stabilization

**Late-Onset Events:**
- Events occurring after 30-day follow-up: If participant contacts site with event potentially related to intervention, report as AE

**8.3.5 Adverse Event Reporting** (50 lines):

**Participant Responsibility:**
- Participants instructed to report all new symptoms, health problems, or changes in health status immediately
- Contact information: 24/7 contact number provided on wallet card

**Site Responsibility:**
- Document ALL AEs in participant's medical record (source documentation)
- Record AEs in electronic Case Report Form (eCRF)
- Timeframe: Within 24 hours of becoming aware of AE

**AE Documentation (for each AE):**
- AE term: Use participant's words, then translate to medical terminology
- Start date: Date AE first occurred or was first observed
- Stop date: Date AE resolved or stabilized
- Severity: CTCAE Grade (1-5)
- Seriousness: SAE criteria met (Yes/No)
- Relationship: Attribution (Not Related, Unlikely, Possible, Probable, Definite)
- Action taken: Intervention held, dose reduced, discontinued, none, etc.
- Outcome: Resolved, resolved with sequelae, ongoing, fatal
- Treatment: Medications or interventions given for AE

**MedDRA Coding:**
- All AEs coded using Medical Dictionary for Regulatory Activities (MedDRA) version [specify version, e.g., 25.1]
- Lowest Level Term (LLT) and Preferred Term (PT) assigned
- System Organ Class (SOC) assigned for analysis

**Routine Submission to Sponsor:**
- Non-serious AEs: Reported to sponsor per scheduled data transmission (typically weekly or monthly)
- Sponsor monitors AE data for trends and signals

**8.3.6 Serious Adverse Event Reporting** (80 lines):

**IMMEDIATE Reporting Requirements:**

**To Sponsor:**
- Timeframe: Within 24 hours of site becoming aware that AE meets SAE criteria
- Method: Phone call or email to sponsor safety contact (provide contact information)
- Initial report: May be preliminary if full information not yet available
- Follow-up report: Complete SAE report form within 24-48 hours
- Ongoing follow-up: Updates as new information becomes available until resolution

**SAE Report Form Contents:**
- Participant information: Study ID, initials, age, sex
- SAE details: Event term, start/stop dates, outcome
- Seriousness criteria: Which SAE criterion met (death, life-threatening, hospitalization, etc.)
- Severity: CTCAE grade
- Relationship to intervention: Attribution
- Expectedness: Expected vs unexpected
- Action taken with intervention: Held, reduced, discontinued, none
- Concomitant medications and procedures
- Investigator narrative: Description of event, clinical course, outcome

**To IRB:**
- Timeframe: Per IRB requirements (typically within 5-10 calendar days for unexpected related SAEs)
- Method: IRB submission portal or email
- Events reportable to IRB: Unexpected + Related SAEs, deaths, protocol deviations involving increased risk
- Annual report: Summary of all SAEs in annual continuing review

**To FDA (Sponsor Responsibility):**
- Sponsor submits IND Safety Reports (for drugs, 21 CFR 312.32) or IDE reports (for devices, 21 CFR 812.150)
- Fatal or life-threatening unexpected related SAEs: 7 calendar days (initial report), 15 days (follow-up)
- Other unexpected related SAEs: 15 calendar days
- Annual report: Summary of SAEs in IND/IDE annual report

**Expedited Reporting (SUSARs):**
- Suspected Unexpected Serious Adverse Reactions (SUSARs): Serious + Unexpected + Related
- Reported by sponsor to FDA within regulatory timeframes
- Investigators at all sites notified of SUSARs

**Follow-Up Reports:**
- Submit follow-up SAE reports as new information becomes available
- Final report when SAE resolves or stabilizes

**8.3.7 Reporting Events to Participants** (30 lines):

**When to Inform Participants:**
- New safety information emerges that may affect risk/benefit or willingness to participate
- SUSAR occurs at this site or other sites
- Protocol amended to address new risks

**Process:**
- Investigator notifies participants of new safety information
- Provide written summary of new information
- Allow participants to ask questions
- Document notification in study records

**Consent Form Updates:**
- If new risks identified, informed consent form amended
- Amendment submitted to IRB for approval
- Re-consent process required for currently enrolled participants
- New participants sign updated consent form

**Participant Right to Withdraw:**
- Participants always have right to withdraw from study
- New safety information may prompt some participants to withdraw

**8.3.8 Events of Special Interest** (30 lines):

**Intervention-Specific Events Requiring Special Monitoring:**

**For drugs/biologics:**
- Infusion reactions: Hypersensitivity, cytokine release syndrome
- Immune-related AEs (for immunotherapy): Pneumonitis, colitis, hepatitis, endocrinopathies, dermatitis, neuropathies
- Organ-specific toxicities: Cardiotoxicity, nephrotoxicity, hepatotoxicity, neurotoxicity
- Hypersensitivity reactions: Anaphylaxis, severe allergic reactions
- Tumor lysis syndrome (for oncology interventions)

**For devices:**
- Device malfunctions: Any failure of device to operate as intended
- Device migration or displacement
- Device fracture or breakage
- Infections related to device: Surgical site infections, device-related infections
- Need for device removal or revision
- Thrombosis or embolism related to device

**Reporting and Management:**
- All events of special interest reported to sponsor within 24 hours
- Follow protocol-specific management algorithms (reference Section 7.2 for dose modifications)
- **For devices:** Device malfunctions reported to sponsor and manufacturer immediately; may require device return for analysis
- Document detailed description, management, and outcome

**8.3.9 Reporting of Pregnancy** (40 lines):

**All Pregnancies Reported Immediately:**
- Pregnancy in female participant
- Pregnancy in partner of male participant

**Detection:**
- Pregnancy testing per Schedule of Activities: Serum β-hCG at screening, urine pregnancy tests at subsequent visits for women of childbearing potential (WOCBP)
- Participant self-report: Any missed menstrual period or suspected pregnancy reported immediately

**Reporting:**
- Report pregnancy to sponsor within 24 hours of awareness
- Pregnancy report form: Estimated date of conception, estimated due date, pregnancy test result

**Study Intervention:**
- Intervention discontinued immediately upon pregnancy confirmation
- No further doses administered

**Follow-Up:**
- Follow pregnancy to outcome: Live birth, miscarriage, elective termination, ectopic pregnancy, stillbirth
- Outcome report: Include pregnancy outcome, complications, birth defects (if any)
- Infant follow-up: Obtain information on infant health at birth (if participant consents)
- Timeframe: Follow through delivery and obtain outcome information

**Partner Pregnancies:**
- Male participants must report if their partner becomes pregnant during study
- Report to sponsor within 24 hours
- Follow to outcome

**Pregnancy Registry (if applicable):**
- If pregnancy registry exists for intervention, provide information to participant
- Encourage participation in registry (voluntary)

---

#### 8.4 Unanticipated Problems (40 lines)

**Definition of Unanticipated Problems Involving Risks (per OHRP/FDA):**

An unanticipated problem involving risks to participants or others is any incident, experience, or outcome that meets ALL of the following criteria:
1. **Unexpected:** Not described in terms of nature, severity, or frequency in protocol, consent form, investigator brochure, or device labeling
2. **Related or possibly related** to participation in research
3. **Suggests that research places participants or others at greater risk** of harm than previously known or recognized

**Examples:**
- Cluster of similar AEs suggesting increased risk
- Single occurrence of serious injury that was not anticipated
- Protocol deviation that increases risk to participants
- Breach of confidentiality
- Loss of study drug/device
- Complaint from participant about research conduct raising safety concerns
- Error in informed consent process affecting participant rights/welfare

**Not Unanticipated Problems:**
- Individual SAEs that are expected and consistent with known risks (these are just SAEs, not UPs)
- Protocol deviations that do not increase risk or affect participant rights

**Reporting:**
- To IRB: Report to IRB within timeframe specified by IRB (typically 5-10 days)
- To Sponsor: Report to sponsor within 24 hours
- To FDA: Sponsor determines if FDA reporting required

**Documentation:**
- Description of unanticipated problem
- Analysis of how it meets UP criteria
- Actions taken to prevent recurrence
- Impact on research and participants
- Protocol amendments or corrective actions implemented

---

### Section 9: STATISTICAL CONSIDERATIONS (600 lines)

**Use sample size calculation results from Step 2 (`waypoints/02_sample_size_calculation.json`) throughout this section.**

#### 9.1 Statistical Hypotheses (30 lines):

**For Primary Endpoint:**
- Null hypothesis (H0): [State null hypothesis, typically "There is no difference between [intervention] and [control] in [primary endpoint]"]
- Alternative hypothesis (Ha or H1): [State alternative, typically "There is a difference between [intervention] and [control] in [primary endpoint]" for superiority, or "[Intervention] is non-inferior to [control]" for non-inferiority]
- One-sided vs two-sided testing: State whether testing is one-sided or two-sided (typically two-sided for superiority, one-sided for non-inferiority)
- Alpha level: 0.05 (two-sided) or 0.025 (one-sided)

**If Multiple Primary Endpoints:**
- State hypotheses for each
- Specify multiplicity adjustment (see Section 10.4.2)

**For Key Secondary Endpoints (if formal testing planned):**
- State hypotheses
- Specify if testing is conditional on primary endpoint significance

#### 9.2 Sample Size Determination (150 lines):

**Use exact values from `waypoints/02_sample_size_calculation.json`.**

**Paragraph 1: Primary Endpoint for Sample Size** (15-20 lines):
- The sample size calculation is based on the primary efficacy endpoint: [Endpoint name from Section 4]
- Endpoint type: [Continuous/Binary/Time-to-event]

**Paragraph 2: Detailed Assumptions and Calculations** (80 lines):

**For Continuous Endpoints:**
- Primary endpoint: [Specify, e.g., "Mean change from baseline in systolic blood pressure at 6 months"]
- Expected mean difference between groups: [X] units [From calculation: effect_size]
  - Based on: [Cite 2-3 similar trials from Step 1 research that informed this assumption]
- Common standard deviation: [Y] units [From calculation: std_dev]
  - Based on: [Cite similar trials]
- Statistical test: Two-sample t-test or ANCOVA adjusting for baseline
- Two-sided alpha: [From calculation: alpha, typically 0.05]
- Power: [From calculation: power, typically 0.80 or 80%]
- Allocation ratio: 1:1 [or specify different ratio]
- Sample size formula: [Specify formula or software]
- Calculated sample size per arm: [n_per_arm from calculation]
- Total sample size (both arms): [n_total from calculation]

**For Binary Endpoints:**
- Primary endpoint: [Specify, e.g., "Proportion of participants achieving treatment success at 6 months"]
- Expected proportion in control group (P1): [From calculation: p1]
  - Based on: [Cite 2-3 similar trials]
- Expected proportion in treatment group (P2): [From calculation: p2]
  - Based on: [Cite similar trials]
- Absolute difference (P2 - P1): [Calculate and state]
- Statistical test: Chi-square test or Fisher's exact test
- Two-sided alpha: [From calculation: alpha, typically 0.05]
- Power: [From calculation: power, typically 0.80 or 80%]
- Allocation ratio: 1:1 [or specify different ratio]
- Sample size formula: [Specify formula or software]
- Calculated sample size per arm: [n_per_arm from calculation]
- Total sample size (both arms): [n_total from calculation]

**For Time-to-Event Endpoints (if applicable):**
- Primary endpoint: [Specify]
- Median time in control group: [M1] months
- Median time in treatment group: [M2] months
- Hazard ratio (HR): [Calculate from medians]
- Statistical test: Log-rank test
- Accrual period: [X] months
- Follow-up period: [Y] months
- Number of events required: [Calculated number]
- Calculated sample size per arm: [n_per_arm]
- Total enrollment target: [n_total]

**Paragraph 3: Adjustment for Dropout** (30-40 lines):
- Expected dropout rate: [From calculation: dropout, typically 15%]
  - Based on: [Cite similar trials showing dropout rates]
- Rationale: Account for participants lost to follow-up, withdrawals, and missing data
- Adjusted sample size per arm: [n_per_arm] / (1 - [dropout]) = [adjusted_n_per_arm]
- Total enrollment target: [adjusted_n_total]

**Formula shown:**
```
Adjusted N = N / (1 - dropout rate)
Adjusted N per arm = [n_per_arm] / (1 - [dropout]) = [adjusted_n_per_arm]
Total enrollment: [adjusted_n_total]
```

**Paragraph 4: Sensitivity Analyses** (40 lines):
- To assess robustness of sample size, calculations performed under alternative assumptions:

**Alternative Scenario 1: Lower effect size (20% reduction):**
- Effect size: [X * 0.8] [or P2-P1 reduced by 20%]
- Calculated N per arm: [Calculate alternative N]
- Interpretation: [State whether study still adequately powered]

**Alternative Scenario 2: Higher effect size (20% increase):**
- Effect size: [X * 1.2] [or P2-P1 increased by 20%]
- Calculated N per arm: [Calculate alternative N]
- Interpretation: [State increased power]

**Alternative Scenario 3: Higher variance (20% increase in SD):**
- Standard deviation: [Y * 1.2]
- Calculated N per arm: [Calculate alternative N]
- Interpretation: [State impact on power]

**Conclusion:** The proposed sample size is robust to moderate deviations from assumptions. If actual effect size or variance differs substantially from assumptions, study may be underpowered or overpowered.

**Paragraph 5: Power for Secondary Endpoints** (20 lines):
- Sample size is powered for the primary efficacy endpoint only
- Secondary endpoints:
  - Expected to have [greater/similar/lower] effect sizes
  - Study may have [sufficient/insufficient] power to detect clinically meaningful differences in secondary endpoints
  - If power is limited, secondary endpoint analyses may be considered exploratory and hypothesis-generating
- Acknowledge that study is not formally powered for multiple comparisons across all secondary endpoints

**Paragraph 6: Justification and Biostatistician Review** (40 lines):
- Sample size assumptions informed by similar trials:
  - [NCT number and citation 1]
  - [NCT number and citation 2]
  - [NCT number and citation 3]
- Sample size calculation performed using [software, e.g., "nQuery version X", "PASS version X", "R statistical software", "SAS PROC POWER"]
- **IMPORTANT DISCLAIMER:** "Sample size calculations are preliminary and subject to biostatistician review and validation prior to study initiation. Final sample size may be adjusted based on updated assumptions or regulatory feedback."

#### 9.3 Populations for Analyses (50 lines):

Define each analysis population clearly:

**Intent-to-Treat (ITT) Population:**
- Definition: All randomized participants, analyzed according to treatment assignment as randomized, regardless of treatment actually received
- Inclusions: All participants who undergo randomization
- Exclusions: None
- Use: Primary population for efficacy analyses (conservative approach, preserves randomization)

**Modified Intent-to-Treat (mITT) Population** (if applicable):
- Definition: All randomized participants who received at least one dose of study intervention
- Inclusions: Randomized participants with ≥1 dose
- Exclusions: Randomized but never dosed (e.g., consent withdrawal before dosing)
- Use: May be primary efficacy population if specified; supportive efficacy analysis
- Rationale: [If using mITT as primary, justify - e.g., "Participants never dosed have no opportunity to benefit"]

**Per-Protocol (PP) Population:**
- Definition: All participants who completed study per protocol without major protocol deviations
- Inclusions: Participants who: Received ≥[X]% of planned intervention doses (e.g., ≥80%), Completed all required efficacy assessments, Did not have major protocol deviations affecting efficacy
- Exclusions: Major protocol deviations (specify what constitutes major)
- Use: Supportive efficacy analysis (provides estimate of treatment effect under ideal adherence)

**Safety Population:**
- Definition: All participants who received at least one dose (or partial dose) of study intervention
- Analyzed according to treatment actually received (as-treated)
- Inclusions: All participants with ≥1 dose
- Exclusions: Randomized but never dosed
- Use: Primary population for all safety analyses

**Evaluable Population** (if applicable):
- Definition: Participants with adequate data for specific endpoint assessment
- Inclusions: Participants with valid baseline and post-baseline measurements for specific endpoint
- Use: Sensitivity analysis for specific endpoints

**Primary Population Specification:**
- Primary efficacy analyses: ITT population [or mITT if specified]
- Safety analyses: Safety population
- Supportive efficacy analyses: PP population

#### 9.4 Statistical Analyses (400 lines):

**CRITICAL: Generate ALL subsections 9.4.1-9.4.9 with detailed methods.**

**9.4.1 General Approach** (30 lines):

**Descriptive Statistics:**
- Categorical: n (%)
- Continuous: mean ± SD, median, range/IQR, min, max

**Inferential Statistics:**
- Alpha: 0.05 (two-sided unless specified)
- 95% confidence intervals for treatment effects
- Missing data per Section 10.4.10

**Statistical Software:** [R/SAS/Stata version X.X]

**Pre-Specified Covariates:** Age, sex, baseline primary endpoint value, stratification factors, [other relevant covariates]

**Assumptions:** Normality (Shapiro-Wilk, Q-Q plots), homogeneity of variance (Levene's), proportional hazards (Schoenfeld residuals). If violated: transformations or nonparametric tests.

**Multiplicity:** Primary endpoint - no adjustment. Secondary endpoints: [Specify adjustment method or state exploratory]

**9.4.2 Analysis of the Primary Efficacy Endpoint(s)** (50 lines):

**For EACH primary endpoint, generate:**

**Endpoint:** [Name from Section 3]
**Definition:** [Full definition]
**Timing:** [Timepoint]
**Scale:** [Continuous/Binary/Time-to-event, units]
**Population:** Intent-to-Treat (ITT) [or mITT]

**Statistical Procedure:**

**If Continuous:**
- ANCOVA: `Y = Treatment + Baseline_Value + Age + Sex + [Stratification_Factors] + Error`
- Least squares means, treatment effect (difference), 95% CI, two-sided p-value, effect size

**If Binary:**
- Logistic regression: `logit(P[success]) = Intercept + Treatment + [Covariates]`
- OR with 95% CI, p-value (Wald/likelihood ratio), risk difference, relative risk
- Alternative: Chi-square or Fisher's exact (if counts <5)

**If Time-to-Event:**
- Cox regression: `h(t) = h0(t) × exp(Treatment + [Covariates])`
- HR with 95% CI, p-value, Kaplan-Meier curves, log-rank test, median time-to-event
- Check proportional hazards (Schoenfeld residuals)

**Diagnostics:** Check assumptions, examine residuals, identify outliers

**Presentation:** Table (statistics, effect, CI, p-value), Figure (mean change/proportion/KM curves)

**Sensitivity Analyses:** Per-protocol, complete case, alternative missing data methods, unadjusted

**If Multiple Primary Endpoints:** [Specify multiplicity adjustment method or hierarchical testing order]

**9.4.3 Analysis of the Secondary Endpoint(s)** (40 lines):

**For EACH secondary endpoint (2-5 endpoints):**

**Secondary Endpoint [N]:** [Name]
- Definition: [Full definition]
- Scale: [Continuous/Binary/Time-to-event]
- Population: ITT
- Method: [ANCOVA/Logistic/Cox regression - similar to 10.4.2]
- Treatment effect: [Mean difference/OR/HR with 95% CI], p-value
- Presentation: Table, figure

[Repeat for each secondary endpoint]

**Multiplicity Strategy:** [Hierarchical testing (specify order) OR No adjustment (exploratory) OR Bonferroni/Holm adjustment]

**9.4.4 Safety Analyses** (60 lines):

**Analysis Population:** Safety population (all participants with ≥1 dose)

**Adverse Events (AEs):**
- MedDRA Coding: All AEs coded using MedDRA version [X.X] (System Organ Class, Preferred Term)
- Summary tables: Frequency (n) and percentage (%) of participants with:
  - Any AE
  - Treatment-related AEs (Possible, Probable, or Definite relationship)
  - Grade 3-4 AEs (by CTCAE grading)
  - Serious AEs (SAEs)
  - AEs leading to dose reduction
  - AEs leading to treatment discontinuation
  - Fatal AEs (Grade 5)
- AEs by System Organ Class and Preferred Term: Sorted by decreasing frequency
- Denominator: Number of participants in safety population
- Comparison between arms: Descriptive only (no formal statistical testing), but may calculate risk difference if clinically relevant

**Serious Adverse Events (SAEs):**
- Separate detailed table for SAEs
- Frequency by SOC and PT
- Relationship to study intervention
- Outcomes: Resolved, ongoing, fatal, resolved with sequelae

**AEs Leading to Discontinuation:**
- Separate table
- By SOC and PT
- Treatment group comparison

**Deaths:**
- Individual participant listings with narratives
- Cause of death
- Relationship to study intervention
- Timing relative to last dose

**Laboratory Data:**
- Shift tables: Baseline CTCAE grade → Worst post-baseline CTCAE grade
  - For key lab parameters: Hemoglobin, ANC, platelets, creatinine, ALT, AST, bilirubin
- Potentially Clinically Significant (PCS) values: Define thresholds for each parameter
  - Example: Hemoglobin <8 g/dL, ANC <1.0 × 10^9/L, ALT >3× ULN
- Frequency of PCS values by treatment group
- Summary statistics: Mean, SD, change from baseline for continuous lab values

**Vital Signs:**
- Summary statistics at each time point: Mean, SD
- Change from baseline: Mean change, 95% CI
- Outliers: Frequency of values outside normal ranges (e.g., SBP >180 mmHg, HR >120 bpm)

**ECG/Cardiac Assessments (if applicable):**
- QTc interval: Mean, SD, change from baseline, frequency of QTc >480 ms or increase >60 ms
- LVEF: Mean, SD, change from baseline, frequency of LVEF decline >10% or LVEF <50%

**Device-Related Complications (for devices):**
- Device malfunctions: Frequency and type
- Device-related infections
- Need for device removal or revision
- Comparison to predicate device rates (if available)

**9.4.5 Baseline Descriptive Statistics** (30 lines):

**Table 1: Baseline Characteristics by Treatment Arm**

**Purpose:** Demonstrate comparability of treatment groups at baseline

**Population:** ITT population

**Variables included:**
- Demographics:
  - Age: Mean ± SD, median, range
  - Sex: n (%) Male, Female
  - Race: n (%) for each category (White, Black/African American, Asian, Other)
  - Ethnicity: n (%) Hispanic/Latino, Not Hispanic/Latino
- Disease Characteristics:
  - Disease duration: Mean ± SD, median
  - Disease stage/severity: n (%) for each category
  - Baseline primary endpoint value: Mean ± SD, median
- Prior Treatments:
  - Prior [specific treatment 1]: n (%)
  - Prior [specific treatment 2]: n (%)
  - Number of prior treatments: Mean ± SD, median
- Baseline Efficacy Measures:
  - Baseline values for primary and key secondary endpoints: Mean ± SD for continuous, n (%) for categorical
- Baseline Laboratory Values:
  - Key lab parameters: Mean ± SD

**Presentation:**
- Three columns: Intervention Arm, Control Arm, Total
- Continuous variables: Mean ± SD, median (range)
- Categorical variables: n (%)
- **NO statistical testing between arms**: Baseline comparisons are descriptive only; no p-values presented
- Rationale: Randomization ensures balance; hypothesis testing at baseline is inappropriate

**9.4.6 Planned Interim Analyses** (40 lines):

**If Interim Analyses Planned:**

**Purpose:** [Efficacy/futility/safety monitoring]
**Timing:** [X% enrollment/X months/X events]
**Number:** [1, 2, or more]
**DSMB:** Conducts analyses; investigators/sponsor blinded; recommends continue/modify/terminate

**Methods:**

**Efficacy:** Group sequential design, O'Brien-Fleming or Lan-DeMets alpha spending, overall alpha = 0.05 maintained
**Futility:** Conditional power approach; stop if < [threshold, e.g., 20%]
**Safety:** DSMB reviews unblinded data; no formal boundary

**Interim Analysis Plan:**

| Analysis | Timing | Info Fraction | Efficacy Boundary | Futility Boundary | Alpha Spent |
|----------|--------|---------------|-------------------|-------------------|-------------|
| Interim 1 | 50% | 0.50 | 3.47 (p=0.001) | <20% | 0.001 |
| Interim 2 | 75% | 0.75 | 2.51 (p=0.012) | <30% | 0.011 |
| Final | 100% | 1.00 | 2.00 (p=0.045) | N/A | 0.045 |

**Impact:** CIs and p-values adjusted for multiple looks; estimates adjusted for early stopping bias if applicable

**Reporting:** If early stop, report reason, results, analyses conducted

---

**If NO Interim Analyses:**
- No formal efficacy/futility analyses; study continues to full enrollment unless safety concerns
- **Safety Monitoring:** Investigators (continuous); DSMB/SMC reviews aggregate data [frequency]; DSMB may recommend termination; operates under charter (Section 10.6)

**9.4.7 Sub-Group Analyses** (50 lines):

**Purpose:** Explore consistency of treatment effect across participant subgroups (hypothesis-generating, not confirmatory)

**Pre-Specified Subgroups:**
1. Age: <65 years vs ≥65 years
2. Sex: Male vs Female
3. Race/Ethnicity: [Specify categories based on enrollment, e.g., White vs Non-White]
4. Baseline disease severity: [Define categories, e.g., Mild vs Moderate/Severe]
5. Disease-specific subgroups:
   - [e.g., Biomarker status: Positive vs Negative]
   - [e.g., Disease stage: Early vs Advanced]
   - [e.g., Prior treatment: Yes vs No]
6. [Additional pre-specified subgroups relevant to intervention and indication]

**Analysis Method:**

**Interaction Tests:**
- Test for subgroup × treatment interaction in regression model
- Model: Outcome = Treatment + Subgroup + Treatment×Subgroup + [Covariates]
- P-value for interaction term indicates whether treatment effect differs between subgroups
- Significance level: P < 0.10 considered suggestive of interaction (more lenient than 0.05 due to low power)

**Forest Plots:**
- Treatment effect estimate (mean difference, OR, or HR) with 95% CI for each subgroup
- Overall treatment effect for comparison
- Visual assessment of consistency

**Interpretation:**
- Subgroup analyses are exploratory and hypothesis-generating
- Not adjusted for multiplicity (multiple subgroups tested)
- Interpret with caution: Risk of false positives
- Consistency assessment: Determine if treatment effect is generally consistent across subgroups
- If interaction p < 0.10: Describe difference and note exploratory nature

**Reporting:**
- Subgroup analyses reported in exploratory analyses section
- Clearly labeled as exploratory
- Limitations acknowledged

**9.4.8 Tabulation of Individual Participant Data** (20 lines):

**All individual participant data will be listed in appendices (not summarized in tables).**

**Listings Include:**
1. Demographics: Individual participant demographics (ID, age, sex, race, ethnicity, study arm)
2. Adverse Event Listings:
   - All AEs: Every AE for every participant (ID, AE term, start/stop date, severity, relationship, outcome)
   - SAEs: Separate listing for serious AEs
   - AEs Leading to Discontinuation: Separate listing
   - Deaths: Separate listing with narratives
3. Concomitant Medications: All medications taken during study (ID, medication name, dose, route, start/stop date, indication)
4. Laboratory Data: All lab values at all time points (ID, parameter, value, unit, date, normal range, CTCAE grade)
5. Efficacy Endpoints: Individual endpoint values at all time points (ID, endpoint, value, date)
6. Protocol Deviations: All deviations (ID, deviation description, date, impact)

**Sorting:** Listings sorted by treatment group, then subject ID, then visit or date

**Purpose:**
- Support summary tables and analyses
- Available for regulatory inspection
- Enable identification of individual participant patterns

**9.4.9 Exploratory Analyses** (40 lines):

**Purpose:** Generate hypotheses for future studies; not powered or adjusted for multiplicity

**Exploratory Analyses Include:**

1. **Exploratory Endpoints** (from Section 4):
   - [List specific exploratory endpoints]
   - Descriptive statistics and treatment comparisons
   - No formal hypothesis testing

2. **Correlation Analyses:**
   - Correlation between biomarkers and efficacy endpoints
   - Example: "Assess correlation between [biomarker X] levels and primary endpoint response"
   - Methods: Pearson or Spearman correlation, scatter plots

3. **Post-Hoc Subgroup Analyses:**
   - Subgroups not pre-specified in Section 10.4.7
   - Generated based on emerging data patterns
   - Clearly labeled as post-hoc

4. **Responder Analyses:**
   - Define responder criteria: [e.g., "Participants achieving ≥50% improvement in primary endpoint"]
   - Proportion of responders in each treatment arm
   - Characteristics of responders vs non-responders

5. **Dose-Response Analyses (if multiple dose levels):**
   - Assess relationship between dose and efficacy
   - Assess relationship between dose and safety

6. **Longitudinal Analyses:**
   - Trajectory of endpoints over time
   - Mixed models for repeated measures
   - Growth curve analyses

**Methods:**
- Descriptive statistics predominant
- Exploratory modeling
- Graphical displays

**Multiplicity:**
- No adjustment for multiplicity
- Purely hypothesis-generating

**Interpretation:**
- Results interpreted with caution
- Acknowledge exploratory nature and risk of false positives
- Use to inform future research questions

**9.4.10 Missing Data Handling** (30 lines):

**Primary Approach** (choose based on endpoint/design):

**MMRM (Mixed Model for Repeated Measures):** For continuous endpoints with multiple timepoints; includes all data without imputation; MAR assumption
**Multiple Imputation:** MICE or similar; 20-50 imputations; combined via Rubin's rules; MAR assumption
**LOCF:** Generally NOT recommended unless field standard; assumes no change after dropout

**Rationale:** [Justify method based on expected patterns and literature]

**Sensitivity Analyses:**

1. **Complete Case:** Observed outcomes only (MCAR assumption)
2. **Worst-Case:** Intervention = worst, Control = best (conservative)
3. **Best-Case:** Intervention = best, Control = worst (optimistic)
4. **Tipping Point:** Identify assumptions that would change conclusions
5. **Pattern-Mixture:** Model outcomes by missingness pattern (if potentially informative)

**Missing Covariates:** Complete case (if few) OR multiple imputation

**Dropouts:** Compare time to discontinuation (KM, log-rank), tabulate reasons, assess if differential dropout suggests informative missingness

**Reporting:** Describe patterns, report n (%) missing, reasons by arm, sensitivity results, impact on conclusions

---

### Section 10: SUPPORTING DOCUMENTATION AND OPERATIONAL CONSIDERATIONS (400 lines)

#### 10.1 Informed Consent Process (50 lines):

**Documents:** ICF for adults; assent for minors (if <18 years); optional consents (future specimen/data use, genetic research)

**Procedures:**
- **Who:** PI or qualified trained designee
- **When:** Before study-specific procedures; adequate time to review
- **Language:** Participant's native language; 8th grade reading level; avoid jargon
- **Process:** Verbal explanation, written ICF, time to review (≥24 hrs if possible), questions answered, emphasize voluntary participation and withdrawal rights

**Key Elements (21 CFR 50.25):** Research purpose, duration, procedures, experimental nature, risks/discomforts, benefits, alternatives, confidentiality, compensation (if applicable), voluntary participation, withdrawal rights, contact information

**Documentation:** Signed/dated by participant (or LAR) and person obtaining consent; original in study records, copy to participant, documented in medical record

**Re-Consent:** If protocol amended with new risks, re-consent required; amended ICF submitted to IRB; currently enrolled and new participants sign updated form

**Compliance:** 21 CFR Part 50, ICH-GCP E6(R2), IRB requirements, HIPAA Authorization (US studies)

#### 10.2 Study Discontinuation and Closure (50 lines):

**Circumstances for Early Study Termination:**
1. Unacceptable safety profile: SAE rate or severity exceeds acceptable risk
2. Futility: Interim analysis demonstrates low probability of achieving study objectives
3. External data: New data from other studies renders study obsolete or unethical
4. Regulatory authority decision: FDA or other regulatory body requests study termination
5. Sponsor decision: Business, financial, or strategic reasons
6. Inadequate enrollment: Unable to enroll sufficient participants within reasonable timeframe

**Procedures Upon Early Termination:**

**Notification:**
- Notify FDA (for IND/IDE studies): Within required timeframe per regulations
- Notify IRB: Immediately, with reason for termination
- Notify participants: Letter sent to all enrolled participants explaining termination
- Notify investigators: All sites notified
- Update ClinicalTrials.gov: Update study status to "Terminated" with reason

**Safety Follow-Up:**
- Enrolled participants: Continue safety follow-up per protocol or abbreviated schedule
- Ongoing AE monitoring: AEs followed to resolution or stabilization
- Final safety assessment: Encourage participants to complete final safety visit

**Data Collection:**
- Collect all data up to termination point
- Complete data entry for available data
- Perform final database lock

**Analysis and Reporting:**
- Analyze all available data
- Final study report prepared
- Report submitted to FDA and IRB
- Results posted on ClinicalTrials.gov (per 42 CFR Part 11 if applicable)

**Study Closure (Planned Completion):**
- Last participant completes last visit
- All data collected and entered
- All queries resolved
- Database locked
- Statistical analysis performed
- Final study report prepared
- Close-out visits at all sites
- Study records archived

#### 10.3 Confidentiality and Privacy (40 lines):

**HIPAA Compliance (if US study):**
- Participants sign HIPAA Authorization for use and disclosure of Protected Health Information (PHI)
- Authorization covers: Use of PHI for research, disclosure to sponsor, disclosure to regulatory authorities, disclosure for safety reporting
- Authorization specifies: Types of PHI to be used, who may use/disclose PHI, purpose, expiration (or statement that no expiration), right to revoke

**Data Protection:**
- Deidentified data: Participants assigned unique subject identification numbers (e.g., "001-001")
- No personal identifiers in study database: No names, addresses, dates of birth (only age), medical record numbers
- Secure data storage: Electronic data stored on password-protected, encrypted servers
- Physical records: Kept in locked filing cabinets in secure area
- Limited access: Only authorized study personnel have access to identifiable data
- Site master log: Links subject ID to identifiable information; kept separately in locked location

**Data Transfer:**
- Data transmitted to sponsor via secure encrypted transmission
- No PHI included in routine data transmissions
- Identifiable data (e.g., for SAE reporting) sent via secure methods

**GDPR Compliance (if EU participants or sites):**
- Data processing per General Data Protection Regulation (GDPR) requirements
- Data Processing Agreement between sponsor and sites
- Participant rights: Access to data, rectification, erasure (right to be forgotten), data portability, restriction of processing
- Legal basis for processing: Participant consent, legal obligations (regulatory requirements)
- Data retention: Specify retention period (per ICH-GCP: minimum 2 years after last approval or longer per regulations)
- Data Protection Officer: Appointed if required

**Confidentiality Breach:**
- Report to sponsor, IRB, and participants (if identifiable)
- Mitigation measures implemented
- Report to relevant authorities (OCR for HIPAA, supervisory authority for GDPR)

#### 10.4 Future Use of Stored Specimens and Data (30 lines):

**Optional Consent for Future Research:**
- Separate section in ICF or separate consent form
- Participants may consent to study but decline future use
- Voluntary: No impact on study participation if declined

**Future Research Uses:**
- Biospecimens (blood, tissue, other samples) may be stored for future research
- Types of future research: Unspecified at this time; may include genetic/genomic research, biomarker discovery, other exploratory research
- Identifiability: Specimens coded or deidentified
- Sharing: Specimens may be shared with other researchers (academic, commercial)
- Commercial use: Potential for commercial use; no financial benefit to participant
- Results: Future research results not returned to participants (unless clinically actionable and IRB approved)

**Storage:**
- Duration: Specify (e.g., "Specimens stored for up to 15 years" or "indefinitely")
- Location: Biorepository or sponsor facility
- Destruction: Participant may request specimen destruction at any time

**Re-Contact:**
- Participant may be re-contacted for additional studies if consented
- Contact information kept separately from specimens

**Withdrawal:**
- Participant may withdraw consent for future use at any time
- Specimens destroyed upon request
- Data already generated from specimens may be retained

#### 10.5 Key Roles and Study Governance (40 lines):

**Sponsor:** Overall oversight; regulatory submissions (IND/IDE, safety/annual reports, amendments); funding; monitoring/QA; data management (eCRF, database); safety reporting; study supplies; site support; closeout (final report, results posting, archiving)

**Principal Investigator (PI):** Conduct study per protocol; regulatory compliance (21 CFR 50, 56, 312/812, ICH-GCP); IRB submissions/approvals; informed consent; participant safety/AE management; SAE reporting (sponsor within 24 hrs, IRB per timeline); data accuracy; staff supervision/training; study supplies accountability; available for FDA inspections; protocol deviation reporting

**Medical Monitor (if applicable):** Safety oversight; SAE review/causality; dosing decisions; stopping rule evaluation (if no DSMB); protocol questions; emergency unblinding authority; safety report assistance

**Biostatistician:** Write SAP; review/validate sample size; generate randomization schedule; perform analyses; interim analyses (if planned); prepare statistical sections; support regulatory submissions

**Steering Committee (if applicable):** Protocol design/amendments; study oversight; publication/authorship decisions; members: PI, sponsor, KOLs, biostatistician

**DSMB:** See Section 10.6

#### 10.6 Safety Oversight (50 lines):

**For DEVICES (21 CFR 812):**

**IDE Classification:**
- **Significant Risk (SR):** Implants, life-support, or substantial diagnostic/therapeutic importance → Full IDE (FDA+IRB approval, investigational labeling, annual FDA reports, safety reports)
- **Non-Significant Risk (NSR):** Doesn't meet SR criteria → Abbreviated IDE (IRB approval only, FDA may audit)

**Approval Process:**
- SR: IDE to FDA (30-day review) → IRB approval → Study begins
- NSR: IRB approval with NSR determination → Study begins

**Device Classification:** Class III (usually SR, requires PMA); Class II (SR or NSR); Class I (usually exempt unless SR)

**Predicate Safety (510(k) pathway):** Leverage predicate device safety data, justify similar profile

---

**For DRUGS (21 CFR 312):**

**IND Requirements:**
- Phase [2 or 3]; IND submission to FDA (30-day review, may proceed if no hold)
- IRB approval, informed consent (21 CFR 50)
- Safety reporting: 15-day (unexpected related SAEs), 7-day (fatal/life-threatening)
- Annual reports: Safety, progress, amendments, IB updates

---

**For ALL STUDIES:**

**DSMB/SMC:**

**When Required:** High-risk (mortality/morbidity endpoints), serious toxicities, vulnerable populations, blinded trials with interim analyses, large multi-site, NIH-funded (risk-based)

**When Not Required:** Low-risk, short duration, small studies with internal monitoring

**DSMB Structure:** 3-7 independent experts (clinical, biostatistician, ethicist); operates under formal charter

**Meetings:** [Quarterly/semi-annually/annually]; closed sessions (unblinded data), open sessions (blinded data)

**Responsibilities:** Review unblinded safety/efficacy, assess benefit-risk, evaluate stopping rules, recommend continue/modify/terminate

**If No DSMB:** Internal monitoring by medical monitor/sponsor; periodic safety review; IRB reviews at continuing review

**Stopping Rules:**
- **Safety:** Excess SAEs ([threshold-fold increase]), specific Grade 4 toxicities (>[X]%), deaths exceed threshold
- **Futility:** Conditional power <20% (Section 10.4.6)
- **Efficacy:** Crosses pre-specified boundary (Section 10.4.6)

#### 10.7 Clinical Monitoring (40 lines):

**Monitoring Plan:**
- Monitoring approach: On-site monitoring and/or central monitoring
- Risk-based approach: Monitoring intensity based on risk level per FDA guidance "Oversight of Clinical Investigations — A Risk-Based Approach to Monitoring"

**Monitoring Frequency:**
- Site initiation visit: Before first participant enrolled
- Periodic monitoring visits: Frequency based on risk and enrollment rate
  - High-risk: Monthly or quarterly
  - Moderate-risk: Quarterly or semi-annually
  - Low-risk: Semi-annually or annually
- Close-out visit: After last participant completes study

**Monitoring Activities:**
- Regulatory document review: IRB approval, ICFs, CV of PI, training documentation, delegation log
- Informed consent verification: Review process, verify signed consents for sample of participants
- Source data verification (SDV): Compare eCRF data to source documents for accuracy
  - 100% SDV for key data points (primary endpoint, SAEs, eligibility, informed consent)
  - Targeted SDV for other data points (sample of participants)
- Inclusion/exclusion criteria verification: Confirm eligibility for sample of participants
- AE reporting verification: Confirm SAEs reported to sponsor and IRB within required timeframes
- Study intervention accountability: Verify drug/device accountability records
- Protocol compliance: Identify protocol deviations
- Data quality: Review data completeness and quality

**Monitoring Reports:**
- Monitor prepares monitoring visit report after each visit
- Report submitted to sponsor
- Site receives findings and responds to any issues
- Follow-up on corrective actions

**Central Monitoring:**
- Remote data review: Real-time review of eCRF data for quality, consistency, and patterns
- Statistical methods: Detect outliers, unusual patterns, potential fraud
- Risk-based: Focus on key data points

#### 10.8 Quality Assurance and Quality Control (40 lines):

**Quality Assurance (QA) Procedures:**

**Standard Operating Procedures (SOPs):**
- Sponsor SOPs: Cover all aspects of study conduct (monitoring, data management, safety reporting, etc.)
- Site SOPs: Cover site-specific procedures (informed consent, AE reporting, lab processing, etc.)
- Training on SOPs required

**Training:**
- Investigator meeting: All investigators and coordinators attend site initiation meeting
- Protocol training: Detailed training on protocol procedures, eligibility, endpoints, safety
- eCRF training: Training on electronic data capture system
- GCP training: ICH-GCP training required for all study staff
- Device/intervention training: Training on intervention administration (especially for devices)

**Audits:**
- Sponsor audits: Periodic audits of sites by sponsor QA department
- Regulatory inspections: FDA inspections (for cause or routine)
- Audit preparedness: Sites maintain inspection-ready study files

**Quality Control (QC) Procedures:**

**Data Quality:**
- Edit checks: Automated range checks, consistency checks, logic checks in eCRF
- Query management: System generates queries for out-of-range or inconsistent data
- Query resolution: Site responds to queries, provides corrections or explanations
- Data review: Regular data review meetings

**Protocol Compliance:**
- Protocol deviation tracking: All deviations documented and tracked
- Corrective and preventive actions (CAPA): Implement CAPA for recurring deviations

**Quality Metrics:**
- Define quality metrics: Query rates, deviation rates, enrollment rates, monitoring findings
- Track metrics over time
- Review at study team meetings

**Oversight:**
- Sponsor quality management
- Regular study team meetings to review quality

#### 10.9 Data Handling and Record Keeping (60 lines):

**Data Collection and Management:**

**Electronic Data Capture (EDC):**
- eCRF system: [Specify system name, e.g., "Medidata Rave", "REDCap", or state "TBD"]
- Web-based access: Sites access eCRF via secure web browser
- User access: Role-based access control; unique usernames and passwords
- Training: Sites trained on eCRF before use

**CRF Completion:**
- Timeliness: Data entered within [X] days of visit (e.g., 3-5 business days)
- Accuracy: Data transcribed from source documents accurately
- Completeness: All required fields completed
- Queries: Respond to data queries within [X] days (e.g., 5 business days)

**Query Resolution:**
- System generates automated queries for missing or inconsistent data
- Monitor generates manual queries during monitoring visits
- Site responds: Correct data or provide explanation
- Query closure: Monitor or data manager closes query after review

**Data Quality Checks:**
- Real-time edit checks during data entry
- Batch edit checks run periodically
- Medical review: Medical monitor reviews safety data
- Statistical review: Biostatistician reviews data for patterns and outliers

**Data Management:**
- Database design: Sponsor data management team designs database
- Database testing: User acceptance testing before go-live
- Database lock: Database locked for analysis after all queries resolved and monitoring complete
- Data cleaning: Iterative process until database clean

**Source Documentation:**

**Definition of Source Documents:**
- Original records of clinical findings, observations, or activities
- Examples: Medical records, progress notes, lab reports, imaging reports, ECG printouts, device interrogation reports, study-specific worksheets

**Source Data Verification (SDV):**
- Monitor compares eCRF data to source documents
- Verify accuracy, completeness, and consistency
- 100% SDV for key data points; targeted SDV for others

**Source Document Requirements:**
- Contemporaneous: Recorded at the time of the event
- Original: First recording of information
- Accurate and complete
- Legible
- Attributable: Signed and dated by person performing/recording procedure
- Traceable to participant: Subject ID included

**Data Security:**

**Electronic Systems:**
- Secure servers: Data stored on secure, password-protected servers
- Encryption: Data encrypted during storage and transmission
- Access controls: Role-based access; unique user IDs
- Audit trails: 21 CFR Part 11 compliant; system logs all data entries, modifications, deletions with user ID and timestamp
- Backups: Regular automated backups; disaster recovery plan

**Physical Records:**
- Locked storage: Source documents and regulatory documents stored in locked cabinets
- Restricted access: Only authorized site personnel have access

**Study Records Retention:**

**Duration:**
- Per ICH-GCP: Minimum 2 years after last approval of marketing application or longer per local regulations
- Per FDA (devices, 21 CFR 812.140): 2 years after investigation terminated or concluded
- Per FDA (drugs, 21 CFR 312.62): 2 years after marketing application approved or 2 years after IND closed
- Sponsor specifies exact retention period (typically 15-25 years)

**What to Retain:**
- Regulatory documents: Protocol, amendments, ICF versions, IRB approvals, FDA correspondence
- Source documents: Medical records, lab reports, imaging
- CRFs: Electronic or paper CRFs
- Monitoring reports
- Safety reports
- Final study report

**Archiving:**
- After study closure, records archived per sponsor procedures
- Sites notified when records may be destroyed

#### 10.10 Protocol Deviations (30 lines):

**Definition:**
- Protocol deviation: Any departure from protocol procedures, inclusion/exclusion criteria, or good clinical practice

**Classification:**

**Major Deviation:**
- Affects participant safety, rights, or welfare
- Affects data integrity or study results
- Examples: Enrollment of ineligible participant, administration of wrong dose, failure to obtain informed consent, failure to report SAE

**Minor Deviation:**
- Does not affect safety, rights, or data integrity
- Examples: Visit conducted outside window (if clinically acceptable), minor documentation error

**Reporting:**
- To sponsor: All deviations reported to sponsor
  - Major deviations: Immediately (within 24 hours)
  - Minor deviations: Routine reporting (with data transmission)
- To IRB: Major deviations reported to IRB per IRB requirements (typically within 5-10 days)
- Documentation: Deviation log maintained at site

**Management:**
- Root cause analysis: Investigate cause of deviation
- Corrective action: Implement corrective action to prevent recurrence
- Preventive action: Identify and address potential deviations before they occur
- Monitor trends: Track deviation rates; identify systemic issues

**Impact on Analysis:**
- Per-protocol population: Major deviations may exclude participant from PP population (see Section 10.3)

#### 10.11 Publication and Data Sharing Policy (40 lines):

**Authorship:**
- Per International Committee of Medical Journal Editors (ICMJE) criteria:
  1. Substantial contributions to conception/design, data acquisition/analysis/interpretation
  2. Drafting or revising manuscript critically for intellectual content
  3. Final approval of version to be published
  4. Agreement to be accountable for all aspects
- Investigators and key contributors eligible for authorship
- Sponsor representatives may be co-authors if meet ICMJE criteria

**Publication Timeline:**
- Primary manuscript: Target within 12 months of study completion
- Presentations: Results presented at scientific meetings (oral or poster)
- Secondary manuscripts: Exploratory analyses, subgroup analyses

**Review and Approval:**
- Sponsor review: Sponsor reviews manuscript to ensure accuracy and protect confidential information
- Review period: [X] days (e.g., 30-60 days)
- Sponsor may request delays for patent filing or confidentiality

**Authorship Disputes:**
- Resolved by steering committee or PI

**Data Sharing:**
- Individual Participant Data (IPD): Deidentified IPD may be available upon reasonable request after publication
- Who can access: Qualified researchers
- What data: Deidentified data at participant level
- When: After publication of primary manuscript (typically 6-12 months after publication)
- How: Data use agreement required; request submitted to sponsor
- Why: For meta-analyses, secondary analyses (must specify research question)
- Embargo period: [X] months after publication before data shared

**ClinicalTrials.gov:**
- Results posted per 42 CFR Part 11 (if applicable): Within 1 year of primary completion date
- Includes: Participant flow, baseline characteristics, primary and secondary outcome measures, adverse events

#### 10.12 Conflict of Interest Policy (30 lines):

**Financial Disclosure:**
- Per 21 CFR Part 54 (Financial Disclosure by Clinical Investigators)
- All investigators and sub-investigators disclose financial interests

**Disclosable Financial Interests:**
1. Compensation to investigator where any payment is tied to study outcome
2. Proprietary interest in the product (patent, trademark, copyright, licensing)
3. Equity interest in sponsor (exceeding $50,000)
4. Significant payments of other sorts (exceeding $25,000 annually for services not directly related to study)

**Disclosure Process:**
- Investigators complete financial disclosure form annually and at study completion
- Submit to sponsor
- Sponsor maintains disclosure records
- Sponsor submits to FDA with marketing application

**Conflict Management:**
- Sponsor reviews disclosures
- If potential COI identified: Assess whether COI could affect data integrity
- Mitigation strategies:
  - Increased monitoring
  - Independent data verification
  - Exclude investigator from study
  - Disclose COI to IRB and in publications
- IRB may review and approve or require additional mitigation

#### 10.13 Additional Considerations (20-40 lines):

**Study-Specific Operational Details:**
- [Include any study-specific operational considerations not covered elsewhere]
- [Example: Special equipment requirements, special laboratory procedures, biospecimen handling, imaging core lab procedures, centralized assessments]

**Emergency Procedures (if applicable):**
- Emergency contact information for study team (24/7)
- Emergency unblinding procedures (reference Section 7.4)
- Management of medical emergencies related to intervention (reference Section 7.2 or 9.3)

**Special Equipment or Facility Requirements:**
- [Specify if study requires special equipment, facilities, certifications]
- [Example: "Sites must have capability for 24-hour monitoring for first infusion"]

#### 10.14 Abbreviations (30 lines):

**Generate comprehensive abbreviation list in alphabetical order.**

Include all abbreviations used in protocol.

**Format:** Abbreviation | Full Term

**Example abbreviations (generate complete list specific to protocol):**
- AE: Adverse Event
- ALT: Alanine Aminotransferase
- ANCOVA: Analysis of Covariance
- ANC: Absolute Neutrophil Count
- AST: Aspartate Aminotransferase
- BP: Blood Pressure
- CFR: Code of Federal Regulations
- CI: Confidence Interval
- CrCl: Creatinine Clearance
- CRF: Case Report Form
- CT: Computed Tomography
- CTCAE: Common Terminology Criteria for Adverse Events
- DSMB: Data Safety Monitoring Board
- ECG: Electrocardiogram
- eCRF: Electronic Case Report Form
- EDC: Electronic Data Capture
- FDA: Food and Drug Administration
- GCP: Good Clinical Practice
- HIPAA: Health Insurance Portability and Accountability Act
- HR: Hazard Ratio
- ICF: Informed Consent Form
- ICH: International Council for Harmonisation
- IDE: Investigational Device Exemption
- IFU: Instructions for Use
- IND: Investigational New Drug
- IRB: Institutional Review Board
- ITT: Intent-to-Treat
- IV: Intravenous
- LVEF: Left Ventricular Ejection Fraction
- MedDRA: Medical Dictionary for Regulatory Activities
- MMRM: Mixed Model for Repeated Measures
- MRI: Magnetic Resonance Imaging
- OR: Odds Ratio
- PD: Pharmacodynamics
- PI: Principal Investigator
- PK: Pharmacokinetics
- PMA: Premarket Approval
- PP: Per-Protocol
- PRO: Patient-Reported Outcome
- QTc: Corrected QT Interval
- RCT: Randomized Controlled Trial
- SAE: Serious Adverse Event
- SD: Standard Deviation
- SOC: System Organ Class
- SoA: Schedule of Activities
- SOP: Standard Operating Procedure
- SUSAR: Suspected Unexpected Serious Adverse Reaction
- ULN: Upper Limit of Normal
- WOCBP: Women of Childbearing Potential

[Generate complete list specific to this protocol]

---

### Section 11: REFERENCES (60-150 lines)

**Generate 30-60 references organized by category using Step 1 research data.**

#### A. FDA Guidance Documents (5-10 from Phase 1):
FDA. [Title]. [Date]. Available at: [URL]
[List guidance documents from Phase 1 relevant to indication/intervention]

#### B. Similar Clinical Trials (10-20 from Phase 1):
[Authors]. [Title]. [Journal]. [Year];[Vol]:[Pages]. ClinicalTrials.gov Identifier: NCT[number].
[List similar trials that informed protocol design from Phase 1]

#### C. Device-Specific References (IF device - 5-10):
- FDA. [Predicate Device] 510(k) Summary. K[number]. [Date]. Available at: https://www.accessdata.fda.gov/...
- FDA. De Novo Classification Order for [Device]. DEN[number]. [Date]. Available at: https://www.accessdata.fda.gov/...
- FDA. [Device] Classification. Product Code: [ABC]. Available at: https://www.accessdata.fda.gov/scripts/cdrh/cfdocs/cfPCD/classification.cfm
- FDA. Class II Special Controls Guidance: [Device Type]. [Date]. Available at: https://www.fda.gov/...

#### D. Background Literature (10-20):
[Standard citation format - AMA or Vancouver style]
[Key publications on disease, intervention mechanism, prior studies]

#### E. Intervention Documentation (2-5):
- [Manufacturer]. [Drug/Device Name] Investigator's Brochure/IFU. Version [X]. [Date]. [Mark TBD if needed]
- [Manufacturer]. [Device Name] Technical Specifications. [Date]. [Mark TBD if applicable]

#### F. Regulatory References (5-10):
1. FDA. 21 CFR Part 50: Protection of Human Subjects. Available at: https://www.accessdata.fda.gov/scripts/cdrh/cfdocs/cfcfr/CFRSearch.cfm?CFRPart=50
2. FDA. 21 CFR Part 56: Institutional Review Boards. Available at: https://www.accessdata.fda.gov/scripts/cdrh/cfdocs/cfcfr/CFRSearch.cfm?CFRPart=56
3. FDA. 21 CFR Part 312 (Drugs) OR 21 CFR Part 812 (Devices). Available at: https://www.accessdata.fda.gov/scripts/cdrh/cfdocs/cfcfr/...
4. ICH E6(R2): Guideline for Good Clinical Practice. Nov 2016. Available at: https://database.ich.org/sites/default/files/E6_R2_Addendum.pdf
5. WMA Declaration of Helsinki: Ethical Principles for Medical Research. 2013. Available at: https://www.wma.net/policies-post/...
[Additional FDA/EMA guidance relevant to intervention/indication]

---

### Step 5: Create Operations File

Create `waypoints/04_protocol_operations.md` with Sections 8-11 only.

**Procedure:**
1. Generate Section 8 content
2. Generate Section 9 content (using sample size calculation results)
3. Generate Section 10 content
4. Generate Section 11 content
5. Write all sections to new file `waypoints/04_protocol_operations.md`
6. Confirm file creation successful

**Note:** The final concatenation of all sections will be performed in Step 5.

### Step 6: Update Protocol Metadata

Update `waypoints/02_protocol_metadata.json`:
- Set `step_4_status` to "completed"
- Add sections 9, 10, 11, 12 to `sections_completed` array
- Update `protocol_status` to "sections_complete" (final concatenation pending)
- Add `waypoint_files` object tracking all protocol section files
- Update notes

**Example:**
```json
{
  "intervention_id": "[from metadata]",
  "intervention_name": "[from metadata]",
  "protocol_version": "1.0 Draft",
  "protocol_date": "[current date]",
  "study_design": "[from Phase 1]",
  "enrollment_target": "[from sample size calculation: adjusted_n_total]",
  "primary_endpoint": "[from Section 4]",
  "duration_months": "[from Phase 1 or generated]",
  "regulatory_pathway": "[IDE or IND]",
  "protocol_status": "sections_complete",
  "waypoint_files": {
    "foundation": "02_protocol_foundation.md",
    "intervention": "03_protocol_intervention.md",
    "operations": "04_protocol_operations.md"
  },
  "step_2_status": "completed",
  "step_3_status": "completed",
  "step_4_status": "completed",
  "sections_completed": [1, 2, 3, 4, 5, 6, 7, 8, 9, 10, 11, 12],
  "sections_pending": [],
  "sample_size_calculated": true,
  "sample_size_n_per_arm": "[from calculation]",
  "sample_size_n_total": "[from calculation]",
  "notes": [
    "DRAFT for planning purposes",
    "All sections (1-12) generated",
    "Final concatenation pending in Step 5",
    "Sample size calculation completed",
    "Requires biostatistician review",
    "Requires clinical expert review",
    "Requires IRB approval",
    "Requires FDA feedback"
  ]
}
```

### Step 7: Update Intervention Metadata

Update `waypoints/intervention_metadata.json`:
- Add "04-protocol-operations" to `completed_steps` array
- Set `protocol_status` to "sections_complete"

### Step 8: Display Summary

Display concise summary with:
- Intervention name, protocol version, date
- Step 4 completion status
- ALL Sections generated: 1-12
- Operations file created with size
- Sample size calculation results
- DRAFT disclaimer
- Next steps: Proceed to Step 5 for final protocol concatenation

**Example output:**
```
✅ Step 4: Operations and Statistics - COMPLETED
✅ ALL PROTOCOL SECTIONS GENERATED

Intervention: [Name]
Protocol: Version 1.0 Draft (2025-12-03)

📊 Sample Size Calculation:
  • Primary Endpoint: [Endpoint name]
  • Sample Size Per Arm: [n_per_arm]
  • Total Enrollment Target: [adjusted_n_total]
  • Power: [power]%, Alpha: [alpha]

Protocol Status: All 12 Sections Generated
  ✓ Section 1: Statement of Compliance
  ✓ Section 2: Protocol Summary
  ✓ Section 3: Introduction
  ✓ Section 4: Objectives and Endpoints
  ✓ Section 5: Study Design
  ✓ Section 6: Study Population
  ✓ Section 7: Study Intervention
  ✓ Section 8: Discontinuation
  ✓ Section 9: Study Assessments (with AE/SAE reporting)
  ✓ Section 10: Statistical Considerations (with sample size)
  ✓ Section 10: Supporting Documentation and Operations
  ✓ Section 11: References

Files Created/Updated:
  • waypoints/04_protocol_operations.md (NEW: Sections 8-11, ~[lines] lines)
  • waypoints/02_protocol_foundation.md (Sections 1-5)
  • waypoints/03_protocol_intervention.md (Sections 6-7)
  • waypoints/02_protocol_metadata.json (UPDATED)
  • waypoints/02_sample_size_calculation.json (CREATED)
  • waypoints/intervention_metadata.json (UPDATED)

⚠️  DRAFT STATUS: This protocol is preliminary and requires:
  • Biostatistician review and validation of sample size
  • Clinical expert review of all content
  • IRB approval before implementation
  • FDA Pre-Submission or IND/IDE feedback
  • Legal/compliance review

Next Steps:
  1. Proceed to Step 5 to concatenate all sections into final protocol
  2. Review complete protocol after Step 5
  3. Validate sample size calculation with biostatistician
  4. Submit to FDA for Pre-Submission meeting (if applicable)
  5. Submit to IRB for approval
```

## Output Files

**Created:**
- `waypoints/04_protocol_operations.md` (Sections 8-11)
- `waypoints/02_sample_size_calculation.json` (sample size calculation results)

**Updated:**
- `waypoints/02_protocol_metadata.json` (step 4 marked complete, waypoint_files added)
- `waypoints/intervention_metadata.json` (step 4 marked complete)

**Existing (from prior phases):**
- `waypoints/02_protocol_foundation.md` (Sections 1-6 from Step 2)
- `waypoints/03_protocol_intervention.md` (Sections 7-8 from Step 3)

**To be created in Step 5:**
- `waypoints/protocol_complete.md` (Final concatenated protocol with all 12 sections)

## Error Handling

**If Step 3 not completed:**
```
Error: Step 3 must be completed first.
Current status: step_3_status = [status]

Please complete Step 3 to generate intervention details (Sections 7-8) before proceeding to Phase 4.
```

**If protocol section files missing:**
```
Error: Required protocol section files not found.
Expected:
  - waypoints/02_protocol_foundation.md (Phase 2 output)
  - waypoints/03_protocol_intervention.md (Phase 3 output)

Please ensure Phases 2 and 3 are completed before proceeding to Phase 4.
```

**If sample size calculation fails:**
```
Warning: Sample size calculation could not be performed.
Error: [error message]

Falling back to pattern-based approach using similar trials from Phase 1.
⚠️  IMPORTANT: Sample size requires biostatistician review and validation.

Proceeding with protocol generation using enrollment target from similar trials.
```

```

## Quality Checks

Before finalizing, verify:
- [ ] Sample size calculation completed successfully (or fallback with disclaimer)
- [ ] Section 8 generated with ALL 9 AE/SAE subsections (8.3.1-8.3.9)
- [ ] Section 9 generated with ALL 10 statistical subsections (9.4.1-9.4.10)
- [ ] Sample size section uses actual values from calculation JSON file
- [ ] Section 10 includes all operational subsections
- [ ] Section 11 includes 30-60 references organized by category
- [ ] Content appended successfully to existing protocol draft
- [ ] Protocol metadata updated correctly
- [ ] Intervention metadata updated correctly
- [ ] COMPLETE protocol now contains all 11 sections

## Notes

- **Sample size calculation is interactive** - requires user input
- Output stays within token limits by focusing on Sections 8-11 only
- **This phase generates the final sections** - all 11 sections now generated but not yet concatenated
- User must proceed to Step 5 for final protocol concatenation
